Loading

AI capabilities and limitations

Build an accurate mental model of what large language models can and cannot do: next-token prediction, knowledge, working memory, steerability, and context limits.

3.5 hr1 quiz
What you’ll learnBy the end of this course, you’ll be able to
  • Distinguish generative AI from classification and prediction AI, and frame its four core properties as capability-to-limitation continuums
  • Explain the two-stage training process (pretraining and fine-tuning) and recognize the behavioral fingerprints it leaves: sycophancy, verbosity, over-caution, and loose confidence calibration
  • Explain Next Token Prediction as the core generative mechanism and identify where fabrication concentrates
  • Describe how the knowledge cutoff and uneven training coverage shape what a model knows, and recognize when web search, retrieval, or tool use is the fix
  • Explain the context window as a hard-edged limit and apply context-placement strategies like front-loading, chunking, and re-supplying critical information
  • Predict where instruction-following is tight versus loose, and recognize reasoning drift and letter-over-spirit as steerability failures
  • Diagnose real-world AI failures by naming which properties are colliding and choose a targeted fix
  • Connect the four properties to the 4D Framework and practice calibrated trust by locating tasks on each continuum

Most people's first experience with a generative AI system is a mix of delight and confusion. It produces a polished summary of a dense report in seconds, then confidently invents a citation that doesn't exist. It follows a detailed instruction perfectly, then ignores a simple one in the very next message. Without a mental model of what's happening underneath, these moments feel random — and it's hard to know whether to trust the next output, or how to fix the last one.

This course gives learners that mental model. It's the companion to AI Fluency: Framework & Foundations: where that course teaches the human competencies (Delegation, Description, Discernment, Diligence), this one teaches the machine properties those competencies are responding to. The two are designed to be taken in either order, and together they form a complete picture of effective human-AI collaboration.

We organize the course around four properties that shape what an AI system can and can't do for you: Next Token Prediction (where AI answers come from), Knowledge (what the model actually knows, and why it can be confidently wrong), Working Memory (what it's paying attention to right now, and what falls off the edge), and Steerability (how much control your instructions really give you). Each property sits on a spectrum from capability to limitation, and each section pairs a short explanation with a hands-on exercise so you can feel where the edges are rather than just read about them.

The final section looks at what happens when these properties collide — because in real use, they always do. A long document pushes against working memory while also straying into knowledge the model doesn't have; a vague instruction tests steerability at the same moment next-token prediction is reaching for whatever sounds most plausible. We close with a practical diagnostic: how to look at an unexpected output, recognize which kind of unexpected it is, locate roughly where on the capability-to-limitation continuum your task landed, and respond with a targeted fix instead of a generic retry.

None. This course assumes no technical background and no prior experience with AI tools. If you've already completed AI Fluency: Framework & Foundations, you'll recognize where each property connects to the 4Ds — but it's not required.

Who this is for

Anyone who uses, or is about to start using, generative AI in their work or studies and wants to understand why it behaves the way it does. Educators, students, knowledge workers, and team leads will all find the same core model useful, because the properties it describes don't change across use cases.

Inside the course

Getting started

3 lessons

The word 'AI' covers a lot of ground. This section narrows it to the kind of system you'll actually be working with — large language models — and explains how two training stages, pretraining and fine-tuning, turn a raw text predictor into the helpful assistant you interact with. Along the way you'll meet the four-property framework that organizes the rest of the course.

Next Token Prediction

2 lessons

Every answer an AI gives is built one token at a time, by predicting what should come next. This section shows what that means in practice: why the model is excellent at well-worn paths like summarizing or reformatting, why it can produce things that sound true but aren't, and how to recognize when a task is pushing into territory where prediction alone isn't enough.

Knowledge

2 lessons

A model knows what was in its training data — frequently, recently, and consistently. This section unpacks what that implies: it's strong on mainstream topics and popular languages, weaker on anything rare, recent, niche, or contested. You'll practice judging where a question sits on that spectrum, so you know when to trust the answer and when to bring your own sources.

Working Memory

2 lessons

The context window is the model's working memory: everything it can pay attention to right now, and nothing else. This section covers what fits, what quietly falls off the edge, why attention isn't uniform across a long document, and why a fresh session doesn't remember the last one. You'll learn to size up a task against the window before you start, instead of discovering the limit mid-conversation.

Steerability

2 lessons

Your instructions are how you steer — but not all instructions land equally. Short, concrete, verifiable asks ('respond as a table', 'under 100 words') work reliably; long reasoning chains, abstract requests, and demands for native precision are where steering starts to slip. This section helps you tell the difference and rewrite a wobbly instruction into one the model can actually follow.

Putting it all together and next steps

3 lessons

Real tasks rarely test one property at a time. A long contract review strains working memory while reaching past the model's knowledge; a vague creative brief tests steerability right where next-token prediction wants to fill in something plausible. This section shows you how the four properties collide, and gives you a diagnostic for any unexpected output: name which property is in play, place the task on its spectrum, and apply a targeted fix instead of just trying again.