Loading

AI Fluency for Builders

This course empowers builders to develop AI fluency — increasing impact and efficiency while staying true to what it means to own the full arc from problem to shipped solution.

9 lessons3 hr1 quizCompletion badge
What you’ll learnBy the end of this course, you’ll be able to
  • Define AI Fluency and the 4D Framework (Delegation, Description, Discernment, Diligence) and explain how each applies to your role as a builder
  • Identify what current AI does well and where it reliably falls short, so you can set clear-eyed expectations for builder tasks
  • Decompose a customer problem across the builder's toolkit and decide what role AI plays at each stage
  • Write acceptance tests that define done before a single line of code exists
  • Translate a user need to precise AI instruction using the Description Chain
  • Evaluate AI-generated work across five lenses: correctness, quality, fit, experience, and responsibility
  • Critique AI-generated designs using feedback specific enough to act on
  • Take full ownership of what you ship and make the call: ship it, fix it, or stop it

At Anthropic, we believe that empowering people with AI, and ensuring that AI makes safe contributions to society, requires engaging with a wide range of human perspectives and experiences. Builders — product people, engineers, and makers — are uniquely positioned to leverage AI to amplify what they create—but only if they can approach it intentionally, with clear judgment and purpose.

This course helps builders develop practical AI collaboration skills through the 4D Framework (Delegation, Description, Discernment, and Diligence). In this course, we’ll explore how the framework applies to real builder tasks—from framing a customer problem to shipping a product—and consider what it means to integrate AI responsibly across the full arc of building.

This course is built in partnership with CodePath, drawing on research with engineers and product builders about their actual needs, concerns, and aspirations for AI adoption.

The work builds on our AI Fluency: Framework & Foundations course, adapted specifically for the builder context where speed of implementation and the human role in judgment create unique considerations for AI collaboration.

This course lightly covers the foundational AI Fluency concepts. However, for deeper understanding, participants should complete AI Fluency: Framework & Foundations before beginning this builder-focused curriculum.

It is also recommended that learners have access to an AI tool for hands-on practice. Examples in this course will use Claude.ai, but any AI assistant will work.

About the partners

This course was created in partnership between Anthropic and CodePath. Anthropic is a frontier AI safety company and the maker of Claude. CodePath is a nonprofit reprogramming computer science education to create the first AI-native generation of builders.

CodePath

Inside the course

Introduction and AI Fluency framework

2 lessons

Define AI Fluency and meet the four interconnected competencies, Delegation, Description, Discernment, and Diligence, that ground every productive AI collaboration in a builder's work. You'll build a reusable brief that hands AI your values, constraints, and context, learn to tell the inner loop from the outer loop, and map your current work to the 4Ds to find your biggest opportunity.

How AI works

1 lesson

Build a working mental model of what generative AI can and can't do reliably. You'll see how large language models like Claude are built, the developments that made them possible, and where they predictably fall short, so you understand why those limits matter for what you choose to build with AI.

The 4D framework for builders

2 lessons

Put Delegation and Description to work on real builder tasks: decide what to hand to AI and what judgment to keep yours, write acceptance tests that define done before a single line of code exists, and follow the Description Chain from a messy user need to a precise instruction AI can act on.

Discernment for builders

2 lessons

Apply Discernment to everything AI produces. You'll evaluate AI-generated code across five lenses and critique AI-built user experiences with feedback specific enough to act on, so "it works" stops being the bar and your taste becomes the differentiator.

Tying it all together

1 lesson

Bring Diligence full circle by owning what you ship, from whether it should exist to whether it's serving users after launch, and learn to make the call to ship it, fix it, or stop it with feedback loops and tests as your safety net.

Wrapping up

2 lessons

Bring all four dimensions of the 4D Framework together, gather resources to keep building your AI fluency after the course, share what you've learned with colleagues, and complete the final course quiz to earn your completion badge.