Loading

AI Fluency for creative work

This course empowers creative professionals to develop AI fluency, making intentional, analysis-driven decisions about AI use in their creative practice while protecting what makes their work theirs.

8 lessons5 hr1 quizCompletion badge
What you’ll learnBy the end of this course, you’ll be able to
  • Understand who this course is for and what it will and won't do
  • Analyze any creative work through the Creative Value Lens and understand how the dimensions interact with each other
  • Break your work's costs into three production constraints: Time, Effort, and Resources
  • Describe the four AI Fluency competencies
  • Describe your practice across what you make, how you make it, and how you work
  • Apply Delegation — Problem Awareness, Platform Awareness, and Task Delegation — to a real project
  • Distinguish five common Delegation decision outcomes
  • Trace the full analytical flow from articulated practice to documented decisions

At Anthropic, we believe that empowering people with AI, and ensuring that AI makes safe contributions to society, requires engaging with a wide range of human perspectives and experiences. Creative professionals are uniquely positioned to shape how AI enters creative work, but only if they approach it intentionally, with clear judgment about what their work is for and what makes it theirs. In that spirit, this course was written and developed by Anthropic in partnership with Professor Rick Dakan from Ringling College of Art and Design and Professor Joseph Feller from University College Cork, the creators of the AI Fluency Framework.

This course helps creators, writers, illustrators, designers, musicians, and other makers build practical AI collaboration skills through the 4D Framework (Delegation, Description, Discernment, and Diligence). It begins from a deliberate starting point of no AI, then gives you two analytical tools, the Creative Value Lens and the Production Lens, to decide whether, where, and how AI belongs in your practice.

The work builds on our AI Fluency: Framework & Foundations course, adapted specifically for the creative context, where authorship, distinctiveness, and the relationship with an audience create unique considerations for AI collaboration.

This course lightly covers the foundational AI Fluency concepts. However, for deeper understanding, participants should complete AI Fluency: Framework & Foundations before beginning this creative-focused curriculum.

It is also recommended that learners have access to an AI tool for hands-on practice. Examples in this course will use Claude.ai, but any AI assistant will work.

Acknowledgments and license

Copyright 2025 Rick Dakan, Joseph Feller, and Anthropic. Released under the CC BY-NC-SA 4.0 license. This course is based on The AI Fluency Framework by Dakan and Feller. Supported in part by the Higher Education Authority, Ireland, through the National Forum for the Enhancement of Teaching and Learning.

Inside the course

Introduction

This video frames the moment creators are in and sets the central stance of the course: begin with no AI use, and from there use the analytical tools introduced in the course to make informed, intentional decisions about AI use in your creative practice.

The Creative Lenses

This video introduces the first analytical tool, the Creative Value Lens, which names three kinds of value creative work produces: Creative Expression, Human Connection, and Distinctiveness. It examines each dimension, how they interact, and how authenticity relates to the value of creative work. This video introduces the Production Lens, which describes Production Constraints, the baseline costs of making creative work, and Technological Complexity, how technology acts on those constraints. It closes on a structural observation: as production constraints fall, the Value Lens dimensions matter more, not less. When baseline output is cheap, the differentiator is what the work is for and what makes it specific.

The AI Fluency Framework

This video introduces the AI Fluency Framework: the ability to interact with AI systems in ways that are effective, efficient, ethical, and safe. The framework breaks fluency into four interconnected competencies: Delegation, Description, Discernment, and Diligence. It examines each competency and demonstrates how they form the Two Nested Loops.

The Inner Loop

This video examines your own creative practice using the inner loop of Description and Discernment: articulating what you do, how you do it, and how you work, and using that articulation to create explicit standards to evaluate work against.

The Outer Loop

This video points your analytical toolkit at an actual decision, using the Delegation-Diligence loop to break down when and how to apply AI to your creative work. AI use in creative practice also brings common pitfalls; this video names them while building the muscle to know when to step back and not delegate.

Putting it all together

This video names the five shapes a Delegation decision tends to take. They split along one clear line: whether AI-generated material appears in the final work the audience encounters. No AI, Consultant, and Tool Builder sit on one side of the line. Co-Creator and Medium sit on the other. This video assembles the full analytical flow using one illustrator's work and workflows to demonstrate how to move from articulating your practice, to analyzing your work using the lenses, to applying Delegation and Diligence to land at different outcomes for different pieces of work.

Conclusion and badge

Complete the course quiz to earn your completion badge.