Loading

AI Fluency for educators

Helps faculty, instructional designers, and education leaders apply the 4D AI Fluency framework to course design, learning materials, and teaching practice.

1.5 hr1 quiz
What you’ll learnBy the end of this course, you’ll be able to
  • Explain how the 4Ds of the AI Fluency Framework (Delegation, Description, Discernment, Diligence) apply to teaching practice
  • Build a reusable teaching context document that captures your pedagogical values, constraints, and student profile
  • Apply the 4Ds to identify essential course content, map the learning journey, and articulate measurable learning objectives
  • Create lecture slides, study guides, in-class exercises, and assessments through AI collaboration grounded in your established context
  • Use the Description-Discernment loop to evaluate and refine AI-generated materials against your students' needs
  • Practice Diligence by verifying accuracy, documenting AI's role, and maintaining academic integrity in AI-assisted course development

At Anthropic, we believe that empowering people with AI, and ensuring that AI makes safe contributions to society, requires engaging with a wide range of human perspectives and experiences. Responsible AI development and engagement isn't something any single discipline or viewpoint can fully address. It demands collaborative approaches that span a wide range of technical, creative, business, scientific, and educational domains. That's why we partnered with educators who bring complementary expertise to create this course on AI collaboration for educators.

This course empowers faculty, instructional designers, and educational leaders to apply the 4D Framework to their own educational practice. Participants will learn to apply the 4D Framework to their own teaching practice, using AI as a thinking partner to enhance course design, create coherent learning materials, and develop authentic assessments while modeling responsible AI collaboration for their students.

This course is the result of a long partnership between Anthropic and professors Rick Dakan from Ringling College of Art and Design and Joseph Feller from University College Cork. It builds on their experiences in training fellow educators and teaching the AI Fluency Framework to their students, and on feedback and questions that arose from our earlier course: AI Fluency: Framework & Foundations This course answers the question: how can I apply this framework to my personal teaching practice?

The work was supported in part by the Higher Education Authority (Ireland) through the National Forum for the Enhancement of Teaching and Learning.

This course lightly covers the foundational AI Fluency concepts. However, for deeper understanding, participants should complete AI Fluency: Framework & Foundations before beginning this educator-focused curriculum.

It is also recommended that learners have active teaching or curriculum development responsibilities as well as access to an AI chat tool for hands-on practice. Examples in this course will use Claude.ai, but any chatbot will work.

About this course

Acknowledgments and license

Copyright 2025 Rick Dakan, Joseph Feller, and Anthropic. Released under the CC BY-NC-SA 4.0 license. This course is based on The AI Fluency Framework by Dakan and Feller. Supported in part by the Higher Education Authority, Ireland, through the National Forum for the Enhancement of Teaching and Learning.

Completion badge

After finishing the course, you will have the opportunity to take a final assessment and earn a completion badge.

Inside the course

Introduction and AI Fluency Framework

2 lessons

A summary of Delegation, Description, Discernment, and Diligence applied to student contexts

AI Fluency applications for educators

2 lessons

Applying the 4D framework to course design and learning materials.