Loading

AI Fluency for pK–12 educators

Helps pK-12 educators build practical AI fluency through the 4D Framework, supporting student learning while staying true to their mission and values. Created in partnership with Teach For America.

3 hr1 quiz
What you’ll learnBy the end of this course, you’ll be able to
  • Define AI Fluency and explain how the 4D Framework (Delegation, Description, Discernment, Diligence) applies to your teaching practice
  • Build a reusable context document that captures your role, students, and goals for future AI collaborations
  • Recognize the capabilities and limitations of generative AI, including hallucinations and knowledge cutoffs
  • Use the Description-Discernment loop to create and evaluate differentiated instructional materials
  • Apply the Delegation-Diligence loop to protect student data and navigate ethical gray areas in your practice
  • Draft personal ethical commitments and an AI value document grounded in your own values
  • Run a complete end-to-end 4D workflow on a real task from your own work

This course is the result of a partnership between Anthropic and Teach For America, drawing on research with pK–12 educators about their actual needs, concerns, and aspirations for AI adoption.

We believe that empowering people with skills to wield AI responsibly, and ensuring that AI makes safe contributions to society, requires engaging with a wide range of human perspectives and experiences. Educators are uniquely positioned to leverage AI for social good.

This course helps pK–12 educators and staff build practical AI collaboration skills through the 4D Framework (Delegation, Description, Discernment, and Diligence) in a human-centered way. In this course, we'll explore how the framework applies to common tasks in education.

This course builds on Anthropic’s AI Fluency: Framework & Foundations course, adapted specifically for the pK–12 educator context where limited resources, multiple stakeholder accountabilities, and mission-driven work create unique considerations for AI collaboration. It also builds on the course Teach For America has produced for its constituents since 2023, as well as their ongoing practice since 2022 working to build AI fluency with and for educators across the United States.

This course lightly covers the foundational AI Fluency concepts. However, for deeper understanding, participants may wish to complete AI Fluency: Framework & Foundations and AI Capabilities and Limitations before beginning this educator-focused curriculum.

It is also recommended that learners have access to an AI tool for hands-on practice. Examples in this course will use Claude.ai, but any AI tool will work.

About the partners

This course was created in partnership between Anthropic and Teach For America. Anthropic is a frontier AI safety company and the maker of Claude. Teach For America is a leadership development organization for those who want to co-create a more just world alongside young people in their communities. Today they are a network of more than 72,000 leaders who started in the classroom and remain in lifelong pursuit of the vision that one day, all children will have the opportunity to attain an excellent education.

Teach For America

AI diligence statement

In the development of this course, we engaged in extensive collaboration with Claude from Anthropic.

The base content for this course came from:

  • The AI Fluency Framework Practical Summary Document by Rick Dakan (at Ringling College of Art and Design) and Joseph Feller (at University College Cork) and related working documents and research notes.
  • Technical and practical content provided by Anthropic. Knowledge about AI in pK–12 education came from Teach For America, drawing on the course they have produced for their constituents since 2023 and their ongoing work since 2022 building AI fluency with and for educators across the United States.

Throughout this process, Claude assisted one or more of the human authors with structural development, resource and exercise design, and content drafting, critiquing, editing and rewriting. The human authors wrote, designed, edited and provided continual vision, expertise, critical judgment, and domain knowledge and made all final decisions about both content and approach.

All AI-generated and co-created content underwent thorough validation, editing, and curation by the human authors. The final materials accurately reflect the human authors' understanding, expertise, and intended pedagogical approach. While AI assistance was instrumental in producing these materials, the human authors maintain responsibility for the content.

This disclosure is made in the spirit of transparency advocated by the AI Fluency Framework and to acknowledge the evolving role of AI in educational content development and other creative and intellectual work.

Acknowledgments and license

Copyright 2026 Anthropic. Created in partnership with Teach For America. Released under the CC BY-NC-SA 4.0 license.

Inside the course

Introduction and AI Fluency framework

3 lessons

Define AI Fluency and learn the four interconnected competencies—Delegation, Description, Discernment, and Diligence—that ground every productive AI collaboration as an educator. You'll articulate your values, goals, and constraints so every future AI interaction starts from the right context.

How AI works

1 lesson

Build a working mental model of what today's AI can and can't do reliably, and explore hands-on with an interactive next-token simulator so you understand why those limits matter for how you put it to work in teaching practice.

Using AI responsibly

3 lessons

Apply the Description-Discernment loop to creating high quality outputs and the Delegation-Diligence loop to working ethically with AI—practicing context-rich prompting, critical evaluation, and responsible data handling on the kinds of tasks you face every day.

Putting it all together

1 lesson

Bring all four dimensions of the 4D Framework together and apply it to a real task from your own work—then plan your next steps and earn your completion badge.