Loading

AI Fluency for pK-12 Train the Trainer

This course empowers pK–12 educators to lead AI fluency training for their colleagues — equipping them with a ready-to-run workshop kit grounded in the 4D Framework, while staying true to educators' mission and values.

45 minNo completion badge
What you’ll learnBy the end of this course, you’ll be able to
  • See how this Train the Trainer kit connects to AI Fluency for pK-12 Educators
  • Understand why educator voice belongs at the center of AI decisions
  • Know what's in the kit and how to use it to run your own session

This course is the result of a partnership between Anthropic and the American Federation of Teachers (AFT), built by educators, for educators.

At Anthropic, we believe that empowering people with skills to wield AI responsibly, and ensuring that AI makes safe contributions to society, requires engaging with a wide range of human perspectives and experiences. Educators are uniquely positioned to leverage AI for social good—and to lead their colleagues in doing the same.

This Train the Trainer course prepares pK–12 educators to facilitate AI fluency learning for other educators. It gives you everything you need to run your own workshop—the deck, the facilitator guide, and grade-band exercises—built around the 4D Framework (Delegation, Description, Discernment, and Diligence). In this course, we'll explore how to bring the framework to a room full of teachers, from opening an honest conversation about AI to committing to a real task.

The work builds on AI Fluency for pK–12 Educators, adapted into a train-the-trainer format so educators can lead this transition in their own schools and districts, on their own terms.

Before facilitating, we recommend completing AI Fluency for pK–12 Educators yourself, so you've built your own fluency with the 4D Framework before guiding others through it. For deeper foundational understanding, participants may also wish to complete AI Fluency: Framework & Foundations.

It is also recommended that learners have access to an AI tool for hands-on practice. Examples in this course will use Claude.ai, but any AI tool will work.

About the partners

This course was created in partnership between Anthropic and the American Federation of Teachers (AFT), built by educators, for educators. Anthropic is a frontier AI safety company and the maker of Claude. The AFT is a union of professionals in education, healthcare, and public service.

Acknowledgments and license

Copyright 2026 Anthropic and the American Federation of Teachers. Based on the AI Fluency Framework developed by Prof. Rick Dakan (Ringling College of Art and Design) and Prof. Joseph Feller (University College Cork). Released under the CC BY-NC-SA 4.0 license.

Inside the course

Welcome

1 lesson

From learner to trainer: what it means to facilitate AI fluency for your colleagues, and how this course prepares you to lead the workshop with confidence.

pK-12 Train the Trainer Kit

3 lessons

Everything you need to run the workshop: how to use the kit, the slide deck with its facilitator guide, and the learner workbook with grade-band exercises built around the 4D Framework.