Loading

AI Fluency for Scientists (beta)

A structured program that teaches you how to approach your work in an AI-fluent way.

40 lessons3 hrNo completion badge
What you’ll learnBy the end of this course, you’ll be able to
  • Get help analyzing sensitive data without sharing the data
  • Ask for answers you can check, with the code, assumptions and sources shown
  • Hand off a whole workflow, and test whether you can trust the result

Each lesson takes 2 to 7 minutes, and most of them are hands-on exercises in Claude.

What you will build

  • A workspace where Claude already knows your research, so you stop explaining it
  • An agent that finds the new papers in your field and reports to you every week
  • A five-task benchmark that shows whether a new model is better at your work

Who this course is for

Working scientists in the life sciences: bench, computational or clinical. No AI experience needed.

Lay the groundwork

Before you give an AI your work, develop a plan for how you will collaborate with it and what data you feel comfortable sharing with it. By the end of this section you will have an understanding of different approaches for collaborating with AI, and rules for what you want to share.

Give AI the context and goals it needs

AIs tend to give generic answers unless they have context about your work. This section shows you what an AI needs to know to be helpful, and how to make that context persist between sessions. By the end of this section you will have an AI that already knows your research, your methods and your goals, plus five experiments to try with it.

Build good habits for working with AI

How you work with an AI affects the result as much as what you ask for. These habits apply to any task and any AI tool, and they keep you in control of your work and your decisions. By the end of this section you will have seven habits that get you better results from any AI tool, while the thinking and the decisions stay yours.

Learn to work agentically

In a chat, you direct every step, so the AI saves you time only while you are there. This section shows you how to hand over a whole workflow, and how to know whether you can trust the result. By the end of this section you will have a tested skill that does part of your work the way you would, and an agent that reports on your field every week.

Find the edge of Claude's evolving capabilities

AI capabilities are advancing rapidly. To be truly AI literate, you'll need to stay adaptive, keep an experimental mindset, and learn to think bigger about what's possible. By the end of this section you will have a first-hand sense of how far AI can go today, and a more ambitious version of one of your own ideas.

Set benchmarks for the progress that matters to you

New models come out often, and their public scores say little about your own work. This section gives you a repeatable way to measure whether AI is getting better at the tasks you care about, and to decide in advance what you will do when it is. By the end of this section you will have your own benchmark, so when a new model comes out you can tell in minutes whether it is better at your work.