Loading

AI Fluency for small businesses

Helps small business owners and staff build practical AI collaboration skills using the 4D Framework: Delegation, Description, Discernment, and Diligence. Applies the framework to everyday business tasks like research, customer data, and operations while staying true to your mission and values.

3.5 hr1 quiz
What you’ll learnBy the end of this course, you’ll be able to
  • Define AI Fluency and the 4D Framework (Delegation, Description, Discernment, Diligence) and explain how each competency applies to small business work
  • Recognize the capabilities and limitations of generative AI, including hallucinations and knowledge cutoffs, to set realistic expectations for business use
  • Apply the Description-Discernment loop to craft effective prompts and critically evaluate AI-generated research before acting on it
  • Practice data hygiene and privacy safeguards when sharing sensitive business information with AI tools
  • Decide which repetitive business tasks are good candidates for AI automation and which should stay human-led
  • Build a repeatable AI-augmented workflow using Product, Process, and Performance Descriptions and plan for Diligence at every stage
  • Draft an AI use policy for your business that addresses transparency, accountability, and concerns about AI dependency
  • Apply the full 4D Framework to a real task from your own business operations

At Anthropic, we believe that empowering people with AI, and ensuring that AI makes safe contributions to society, requires engaging with a wide range of human perspectives and experiences. Small businesses are uniquely positioned to leverage AI to advance their mission—but only if they can approach it intentionally, with resilience and clear purpose.

This course helps small business staff—whether in customer interactions, back-office management, supply chain operations, or leadership—build practical AI collaboration skills through the 4D Framework (Delegation, Description, Discernment, and Diligence). In this course, we’ll explore how the framework applies to common small business tasks, and consider what it means to implement AI across a small business.

This course is the result of a partnership between Anthropic, PayPal, Prospect Butcher, and MAKS Enterprises TIPM Rebuilders, drawing on research with small business professionals about their actual needs, concerns, and aspirations for AI adoption.

The work builds on our AI Fluency: Framework & Foundations course, adapted specifically for the small business context where limited resources, business accountabilities, and customer experience create unique considerations for AI collaboration.

This course lightly covers the foundational AI Fluency concepts. However, for deeper understanding, participants should complete AI Fluency: Framework & Foundations before beginning this small business-focused curriculum.

It is also recommended that learners have access to an AI chat tool for hands-on practice. Examples in this course will use Claude.ai, but any chatbot will work.

About the partners

This course was created in partnership between Anthropic, PayPal, Prospect Butcher Company, and MAKS TIPM Rebuilders. Anthropic is a frontier AI safety company and the maker of Claude. PayPal is a platform that helps businesses of all sizes make selling and shopping simple and secure. Prospect Butcher Company and MAKS TIPM Rebuilders are the two small businesses featured throughout the course — a Brooklyn butcher shop and an automotive power-module rebuilder, each using AI to grow.

PayPalProspect Butcher CompanyMAKS TIPM Rebuilders

AI diligence statement

In the development of the AI Fluency: Framework and Foundations course, we engaged in extensive collaboration with Claude from Anthropic.

The base content for this course came from:

  • The AI Fluency Framework Practical Summary Document by Rick Dakan (at Ringling College of Art and Design) and Joseph Feller (at University College Cork) and related working documents and research notes.
  • Technical/practical content provided by Kristen Swanson and Kyra Atekwana (Anthropic). Knowledge about AI in the small business setting came from Mak Cabessa (MAKS TIPM Rebuilders), Corey Hammond (Prospect Butcher Company), and Jordan Medina (PayPal).

Throughout this process, Claude assisted one or more of the human authors with structural development, resource and exercise design, and content drafting, critiquing, editing and rewriting. The human authors wrote, designed, edited and provided continual vision, expertise, critical judgment, and domain knowledge and made all final decisions about both content and approach.

All AI-generated and co-created content underwent thorough validation, editing, and curation by the human authors. The final materials accurately reflect the human authors' understanding, expertise, and intended pedagogical approach. While AI assistance was instrumental in producing these materials, the human authors maintain responsibility for the content.

This disclosure is made in the spirit of transparency advocated by the AI Fluency Framework and to acknowledge the evolving role of AI in educational content development and other creative and intellectual work.

Acknowledgments and license

Copyright 2026 Anthropic. Created in partnership with PayPal, Prospect Butcher Company, and MAKS TIPM Rebuilders. Released under the CC BY-NC-SA 4.0 license.

Inside the course

Introduction and AI Fluency framework

2 lessons

Define AI Fluency and learn the four interconnected competencies—Delegation, Description, Discernment, and Diligence—that ground every productive AI collaboration in your business. You'll articulate your values, goals, and constraints so every future AI interaction starts from the right context.

How AI works

1 lesson

Build a working mental model of what today's AI can and can't do reliably, so you understand why those limits matter for how you put it to work in your business.

The Description-Discernment loop

1 lesson

Apply the Description-Discernment loop to real research and the Delegation-Diligence loop to working with customer data—practicing context-rich prompting, critical evaluation, and responsible data handling on the kinds of tasks you face every day.

The Delegation-Diligence loop

1 lesson

Putting it all together

2 lessons

Bring all four dimensions of the 4D Framework together to build a repeatable AI-augmented workflow and a short, honest AI use policy that fits your business and your team—then plan your next steps and earn your completion badge.