Loading

AI Fluency for students

Helps students build AI fluency skills for learning, career planning, and academic success through responsible AI collaboration. Applies the 4D framework (delegation, description, discernment, diligence) to student life.

3 hr1 quiz
What you’ll learnBy the end of this course, you’ll be able to
  • Explain what AI Fluency means and why it matters for your academic and professional future
  • Apply the 4D Framework (Delegation, Description, Discernment, Diligence) to your AI interactions as a student
  • Distinguish between using AI to do work for you and using AI to genuinely learn
  • Configure an AI learning partner and living learning journal that enhance rather than replace your learning
  • Use AI for career exploration, CV/resume improvement, and interview practice while maintaining your authentic voice
  • Create a personal AI collaboration policy and maintain your role as "the human in the loop"

You've probably tried AI—maybe to help with an essay, solve a problem, or just explore what it can do. But there's a difference between using AI and being fluent with it. This course teaches students how to collaborate with AI effectively, efficiently, ethically, and safely across learning and career contexts.

Rather than focusing on shortcuts or prompt tricks, this course develops lasting skills through the 4D Framework (Delegation, Description, Discernment, and Diligence). Students learn to use AI as a thinking partner that enhances their learning and career development rather than replacing their own critical thinking and creativity.

Through practical applications in academic work and career planning, students discover how to leverage AI to understand concepts more deeply, develop professional skills, and prepare for a future where AI Fluency is essential. The course emphasizes being 'the human in the loop'— maintaining agency, judgment, and responsibility while working thoughtfully with AI systems.

This course is the result of a long partnership between Anthropic and professors Rick Dakan from Ringling College of Art and Design and Joseph Feller from University College Cork. It addresses the fundamental question students face: how can I use AI to genuinely enhance my learning and career success without compromising my own growth and integrity?

The work was supported in part by the Higher Education Authority (Ireland) through the National Forum for the Enhancement of Teaching and Learning.

This course lightly covers the foundational AI Fluency concepts. However, for deeper understanding, participants should complete AI Fluency: Framework & Foundations before beginning this student-focused curriculum.

It is also recommended that learners have access to an AI chat tool for hands-on practice. Examples in this course will use Claude.ai, but any chatbot will work.

About this course

Acknowledgments and license

Copyright 2025 Rick Dakan, Joseph Feller, and Anthropic. Released under the CC BY-NC-SA 4.0 license. This course is based on The AI Fluency Framework by Dakan and Feller. Supported in part by the Higher Education Authority, Ireland, through the National Forum for the Enhancement of Teaching and Learning.

Completion badge

After finishing the course, you will have the opportunity to take a final assessment and earn a completion badge.

Inside the course

Introduction and AI Fluency Framework

2 lessons

A summary of Delegation, Description, Discernment, and Diligence applied to student contexts

AI Fluency Framework applications for students

2 lessons

Applying the 4D framework to learning and career planning.

Conclusion & badge

2 lessons

Developing personal commitments for responsible AI collaboration and maintaining agency.