Loading

AI Fluency: Framework and foundations

Learn to collaborate with AI effectively, efficiently, ethically, and safely using the 4D framework: Delegation, Description, Discernment, and Diligence.

4 hr1 quiz
What you’ll learnBy the end of this course, you’ll be able to
  • Explain what AI Fluency means and why it matters for collaborating with AI effectively, efficiently, ethically, and safely
  • Apply the 4D framework of Delegation, Description, Discernment, and Diligence to your AI interactions
  • Distinguish Automation, Augmentation, and Agency as three ways of engaging with AI
  • Describe how generative AI and large language models work, including their key capabilities and limitations
  • Make strategic Delegation decisions using Problem Awareness, Platform Awareness, and Task Delegation
  • Communicate clearly with AI through Product, Process, and Performance Description and foundational prompting techniques
  • Evaluate AI outputs, processes, and behavior critically and refine results through the Description-Discernment loop
  • Practice Creation, Transparency, and Deployment Diligence to take responsibility for AI-assisted work

At Anthropic, we believe that empowering people with AI, and ensuring that AI makes safe contributions to society, requires engaging with a wide range of human perspectives and experiences. Responsible AI development and engagement isn't something any single discipline or viewpoint can fully address. It demands collaborative approaches that span a wide range of technical, creative, business, scientific, and educational domains. That's why we partnered with educators who bring complementary expertise to create this foundational course on AI collaboration.

This course is the result of a long partnership between Anthropic and professors Rick Dakan from Ringling College of Art and Design and Joseph Feller from University College Cork. Rick and Joe developed the AI Fluency Framework in 2023-2024, based on their research exploring how AI tools like Claude were transforming creative and business processes. When we saw the framework, we immediately recognized a shared vision: helping people interact with AI effectively and responsibly, beyond just “cool prompts.” Their framework offered exactly the kind of multidisciplinary perspective we believe is essential for navigating AI’s impact on society.

The AI Fluency Framework they created — four interconnected competencies (Delegation, Description, Discernment, and Diligence) — enables more effective, efficient, ethical, and safe human-AI collaboration, regardless of which new AI models or tools emerge. We collaborated to develop this course based on their framework, bringing together our collective expertise in AI systems, education, creativity, and business innovation. The work was supported in part by the Higher Education Authority (Ireland) through the National Forum for the Enhancement of Teaching and Learning.

This framework has already informed undergraduate and postgraduate courses at both Ringling College and University College Cork, as well as staff training initiatives and community outreach events. Now, we’re excited to share these insights more broadly through this open online course.

Our goal is to make AI Fluency accessible and useful to everyone, no matter what stage of AI expertise you find yourself at. We hope you find it valuable in navigating the evolving landscape of AI collaboration.

About this course

Acknowledgments and license

Copyright 2025 Rick Dakan, Joseph Feller, and Anthropic. Released under the CC BY-NC-SA 4.0 license. This course is based on The AI Fluency Framework by Dakan and Feller. Supported in part by the Higher Education Authority, Ireland, through the National Forum for the Enhancement of Teaching and Learning.

Completion badge

After finishing the course, you will have the opportunity to take a final assessment and earn a completion badge.

AI diligence statement

In the development of the AI Fluency: Framework and foundations course, we engaged in extensive collaboration with Claude 3.7 from Anthropic.

The base content for this course came from:

  • The AI Fluency Framework Practical Summary Document by Rick Dakan (at Ringling College of Art and Design) and Joseph Feller (at University College Cork) and related working documents and research notes
  • Slide decks and lecture transcripts from multiple university courses, guest lectures, and research talks delivered by Feller and/or Dakan
  • Technical/practical content provided by Maggie Vo and Drew Bent (Anthropic)

Throughout this process, Claude assisted one or more of the human authors with structural development, resource and exercise design, and content drafting, critiquing, editing and rewriting. The human authors wrote, designed, edited and provided continual vision, expertise, critical judgment, and domain knowledge and made all final decisions about both content and approach.

All AI-generated and co-created content underwent thorough validation, editing, and curation by the human authors. The final materials accurately reflect the human authors' understanding, expertise, and intended pedagogical approach. While AI assistance was instrumental in producing these materials, the human authors maintain responsibility for the content.

This disclosure is made in the spirit of transparency advocated by the AI Fluency Framework and to acknowledge the evolving role of AI in educational content development and other creative and intellectual work.