Loading

The AI-native SDLC playbook

Bring Claude into each stage of your organization's software development lifecycle, so reviews and approvals can keep up with AI-written code.

14 lessons1.5 hrNo completion badge
What you’ll learnBy the end of this course, you’ll be able to
  • Identify what changes at each of the six stages between a traditional and an AI-native SDLC, and choose a first play from the dependency graph
  • Explain how intent.md, a short version-controlled file stating what is wanted, why, and under which constraints, becomes a requirements and design spec in one working session with Claude
  • Choose whether a piece of institutional knowledge belongs in CLAUDE.md, a skill, or a hook
  • Explain how evals rerun whenever the agent's setup changes, how Claude reviews every pull request, and which code people still review by hand
  • Explain how hooks hold actions such as a release until a person approves, and how a production metric leaving its normal range becomes a new intent.md that restarts planning

Many engineering teams still have the same approval gates, reviews, handoffs, and policies, stalling productivity gains made by using agentic coding solutions like Claude Code.

In this guide, we walk through several of our Applied AI team's best practices for integrating Claude internally across each stage of the SDLC to accelerate development and make processes run faster, inspired by working with our customers.

You can also read the full playbook as a single page on the Claude blog.

Who this course is for

This course is for engineering, platform, and security leads whose organization already uses Claude Code and whose approval gates, reviews, and handoffs still run at human speed. It is written for large enterprises, and especially regulated ones, where the review queue cannot be allowed to build and code cannot ship under-reviewed. The plays assume you can change how your organization plans, reviews, tests, and deploys, not only how it writes code.

Prerequisites

To run the plays, you should be comfortable working in Claude Code day to day, and have a Git repository and CI pipeline you are allowed to change. Each play names its own prerequisites under Getting started, and several have none.