Loading

Building Effective Human Agent Teams (Beta)

Explore the benefits of moving from single-player to multiplayer AI and learn how to prepare your team for the shift.

5 lessons45 min1 quizCompletion badge
What you’ll learnBy the end of this course, you’ll be able to
  • Explain how work changes when your team moves from single-player AI to multiplayer AI
  • Distinguish the capabilities of a multiplayer agent from a traditional chatbot
  • Identify the specific team norms that help multiplayer agents support your team effectively
  • Apply the four principles of healthy human-agent teams: clear roles, a written north star, gradual release, and the right information access
Who it’s for

This course is for team leads and innovators whose organizations already use AI in single-player mode and want to make the jump to multiplayer AI. No technical background needed.

About this course

Most of us are using AI in single-player mode. We ask AI to help us complete tasks and it's a trusty assistant. As agents become more capable, many teams are moving from single-player AI to multiplayer AI. This looks a lot less like "donning an AI super suit" and more like building a human-agent team. Building human-agent teams requires intention and skill. This short course follows a team moving from single-player to multiplayer AI. This course gives you a front row seat into what the shift looks like so you can lead the way in your own organization when it comes to multiplayer AI. Of note, this course was created by a human-agent team. Humans wrote and researched all of the content and agents helped with refining animations and exercise ideas.