Loading

Building with the Claude API

The full spectrum of working with Anthropic models using the Claude API: prompting, tool use, RAG, agents, MCP, and production patterns.

67 lessons9 hr8 quizzesCompletion badge

This course is retiring soon.

What replaces it

What you’ll learnBy the end of this course, you’ll be able to
  • Set up and authenticate with the Anthropic API, including API key management and request configuration
  • Implement single and multi-turn conversations with proper message formatting and context handling
  • Configure system prompts and control model behavior using temperature, response streaming, and structured output formats
  • Design and execute prompt evaluation workflows with test dataset generation and automated grading systems
  • Apply prompt engineering techniques including XML tag structuring, example-based learning, and clear directive formulation
  • Integrate Claude's tool use capabilities to extend functionality with custom tools and web search
  • Build retrieval-augmented generation (RAG) systems with text chunking, embeddings, and BM25 search
  • Utilize Claude's extended features including extended thinking mode, image analysis, PDF processing, and citation generation
  • Implement prompt caching strategies to optimize API usage and reduce latency
  • Develop Model Context Protocol (MCP) servers and clients for standardized tool and resource integration
  • Deploy Anthropic Apps including Claude Code for automated development tasks and Computer Use for UI automation
  • Architect agent-based systems with parallelization, chaining, and routing workflows
Who it’s for

Software engineers who need to integrate Claude into production applications. Whether you're building chatbots, automation tools, or AI-powered features, this course covers the implementation patterns you'll need.

Before you start
  • Proficiency in Python programming
  • Basic knowledge of handling JSON data
  • Access to an Anthropic API key

This course provides comprehensive coverage of the Claude API, from basic usage through advanced agent architectures. You'll learn to integrate Claude into applications, implement tool calling, build RAG pipelines, and design both deterministic workflows and flexible agent systems.

Inside the course

Accessing Claude with the API

Start here for the fundamentals. Covers API authentication, basic requests, conversation management, system prompts, and structured output generation.

Prompt engineering techniques

Learn to write prompts that actually work. Focuses on prompting strategies, evaluation frameworks, and systematic testing approaches.

RAG and Agentic Search

Implementation guide for production RAG systems. Covers text chunking, embeddings, hybrid search with BM25, and multi-index architectures.

Model Context Protocol

The protocol for building modular AI applications. Define custom tools and resources, implement MCP servers and clients, handle the full integration lifecycle.

Anthropic apps - Claude Code and computer use

Two powerful Anthropic tools in action. Claude Code accelerates development workflows, Computer Use automates UI interactions. Includes MCP integration patterns.

Agents and workflows

Architecture patterns for autonomous AI systems. Understand parallel execution, operation chaining, conditional routing, and effective debugging strategies.