Loading

Claude 101

Learn to use Claude for everyday work, from your first conversation and effective prompting to projects, artifacts, skills, and connected tools.

13 lessons2.5 hr1 quizCompletion badge
What you’ll learnBy the end of this course, you’ll be able to
  • Explain what Claude is and have an effective first conversation with it
  • Write clear prompts, refine them when results miss, and apply the AI Fluency framework to get better outcomes
  • Distinguish the three shapes of work in the Claude desktop app — working turn by turn, handing work off, and building software — and recognize which one a task calls for
  • Use Projects and Skills to give Claude reusable context, and create and share your work — designs, decks, and documents — as artifacts
  • Connect your tools, company knowledge, and the web with Connectors, Enterprise Search, and Research
  • Apply Claude to tasks across common roles and explore Claude Code, Claude Tag, Claude Design, Claude for Microsoft 365, and Claude in Chrome

Claude 101 is the starting point for anyone bringing Claude into their everyday work. You'll go from your first conversation and the basics of effective prompting through to projects, artifacts, and skills, then on to Connectors, Enterprise Search, and Research for working with your tools, your company's knowledge, and the web. Along the way you'll see how Chat, Cowork, and Code in the desktop app fit different kinds of tasks, and you'll finish with role-based use cases and a tour of Claude Code, Claude Tag, Claude Design, Claude for Microsoft 365, and Claude in Chrome.

Prerequisites

  • A Claude account on any plan (Free, Pro, Max, Ultra, Team, or Enterprise)
  • No prior experience with Claude or other AI assistants needed
  • A few features covered here require a paid plan to try hands-on: Cowork and Research (Pro, Max, Ultra, Team, and Enterprise plans) and Enterprise Search (Team and Enterprise plans). On Team and Enterprise, your admin controls whether designs, decks, and documents are available. Each lesson notes where this applies.

Who this course is for

Anyone getting started with Claude at work. New users who want a guided path from first message to confident daily use, and existing users who want a structured tour of projects, artifacts, skills, Connectors, Enterprise Search, and Research.