Loading

Claude Code in Action

Run long, hands-off Claude Code sessions you can trust: steer, configure, automate, and verify

9 lessons1 hr1 quizCompletion badge
What you’ll learnBy the end of this course, you’ll be able to
  • Steer the work: scope work with plan mode, direct compaction so summaries keep what matters, use the rewind menu to course-correct, and choose between hands-on steering and autonomous goal and loop runs
  • Configure Claude: write a lean CLAUDE.md Claude actually follows, package repeated procedures as skills, pick the right permission mode for each job, and enforce the non-negotiable rules with hooks
  • Automate repeat work: schedule prompts as routines on Anthropic infrastructure, drop to headless mode when a job needs your own pipeline, and wire Claude into pull requests with managed code review and the GitHub action
  • Verify and share: verify unsupervised runs in proportion to how little you watched them, gate turns on real test results with hooks, and package a setup you trust as a plugin your whole team can install
Who it’s for

Developers who already use Claude Code for single prompts and want to move to longer, less supervised, team-wide workflows.

Before you start
  • You already use Claude Code for single prompts
  • Basic familiarity with Git and the command line

Claude Code in Action teaches you to run Claude Code past the quick task and trust the result. You will scope and steer long sessions, write instructions Claude actually follows, enforce the rules that cannot be skipped, hand off work to hands-off and scheduled runs, and verify what came back when no one was watching. By the end you can point Claude at hours of work, walk away, and check what it did with confidence.