Loading

Claude Platform 101

This course teaches developers to build on the Claude Platform from the ground up, whether you've made a few API calls or have only used Claude through a chat window.

1.5 hr1 quiz
What you’ll learnBy the end of this course, you’ll be able to
  • Send your first API request with messages.create and read the structured response
  • Choose the right model for a job (Fable, Opus, Sonnet, or Haiku) by running a simple evaluation and weighing cost and latency
  • Build the agent loop by hand, then collapse it with the SDK's Tool Runner once you understand what it does for you
  • Give Claude reach through tool use and let it reason through hard problems with extended thinking
  • Extend an agent with Anthropic's built-in tools (web search, code execution, web fetch), Skills, and MCP servers
  • Keep a long-running agent inside the context window and affordable with the four context-management patterns
  • Build a managed agent end to end, consuming the event stream as Anthropic runs the loop and reports back
  • Build with the API using Claude Code itself, and review the code an agent writes for you

There's a wide gap between chatting with Claude in a browser tab and building Claude into something you ship. A chat answers a question and the thread ends there. An application sends Claude structured requests, hands it tools, lets it act on real systems, and runs that loop for one user or a million. The Claude Platform exists to close that gap, and it's a different skill from prompting. Getting value out of it means understanding what's in a request, how an agent decides what to do, and where the costs and limits live.

This course teaches developers to build on the Claude Platform from the ground up, whether you've made a few API calls or have only used Claude through a chat window. We start from first principles: what an API request contains, what an agent loop is, how the context window bounds what Claude can see, and how tools and permissions decide what it can do. The techniques later in the course then land as understanding instead of a list of calls to copy.

You'll send your first request and read the response, then choose the right model for a job (Fable, Opus, Sonnet, or Haiku) and weigh the cost-and-latency trade-off on your own examples instead of guessing. From there you'll build the agent loop by hand to see how Claude acts, observes, and decides, then collapse that hand-written loop with the SDK's Tool Runner once you understand what it does for you. You'll give Claude reach through tool use and let it reason through hard problems with extended thinking.

The middle of the course extends an agent beyond your own code: Anthropic's built-in tools (web search, code execution, web fetch) that run on Anthropic's infrastructure, Skills that package a procedure once and reuse it across calls, MCP servers that connect Claude to third-party tools without writing a schema, and the context-management patterns that keep a long-running agent inside the window and affordable past turn ten.

The final section hands work off. You'll learn when to run your own loop and when to let Anthropic run a sandboxed, managed agent for you, then build one end to end, consuming the event stream as Anthropic runs the loop and reports back. A standalone lesson shows you how to build with the API using Claude Code itself, which is also why the rest of the course matters: you need to know what good code looks like to review what an agent writes for you. Most lessons include a code demo you can adapt for your own projects.

Comfort reading and writing code in at least one language, plus basic command-line familiarity. Most demos use the Python SDK (anthropic, installed with pip). The lessons "Your first API call", "What is tool use?" and "Building with Claude Code" use the TypeScript SDK (@anthropic-ai/sdk) with Node and npm. You don't need to be an expert in either language, but you should be able to follow along and run a script. You'll need a Claude Console account and an API key from platform.claude.com. Before your first API call, check that you have credit on the Billing page in the Claude Console. If you have none, add credit there. You don't need prior experience building with LLMs.

Who this is for

Developers who've used Claude in a chat window and want to build it into their own applications, whether you're adding AI features to an existing product or prototyping an agent from scratch. If you've sent a handful of API calls but stalled at "how do I make this act on its own" or "how do I connect it to my real systems," this course is the bridge from a single request to a production agent. You don't need prior agent experience; each lesson builds on the one before it.