Loading

Claude with Amazon Bedrock

Integrating and deploying Claude through Amazon Bedrock: API implementation, tool use, RAG pipelines, agents, and production-ready applications on AWS.

8 hr
What you’ll learnBy the end of this course, you’ll be able to
  • Utilize Anthropic models on Amazon Bedrock for multi-turn conversations and system prompt configuration
  • Build and evaluate prompts using structured approaches
  • Design and integrate custom tools using JSON Schema for function calling and batch processing
  • Develop RAG pipelines with text chunking, embeddings, BM25 search, and contextual retrieval techniques
  • Configure and optimize Claude's advanced features including extended thinking, vision capabilities, and prompt caching
  • Leverage Claude Code for automated debugging and task execution
  • Implement Model Context Protocol (MCP) for defining tools, resources, and prompts in client applications
  • Optimize inference through streaming, temperature control, and structured data extraction
  • Build evaluation frameworks for prompts using model-based and code-based grading approaches
Who it’s for

Devs who want to add AI features to their apps

Before you start
  • Proficiency in Python programming
  • Basic knowledge of handling JSON data
  • AWS account with Bedrock access

This course covers using Claude models through AWS Bedrock API, from basic requests through advanced agent implementations. You'll learn to make API calls, implement tool use, build RAG pipelines, work with MCP servers, and leverage features like Claude Code and computer use for automation.

Inside the course

Course introduction

1 lesson

Start here for the fundamentals.

Working with the API

9 lessons

Covers API authentication, basic requests, conversation management, system prompts, and structured output generation.

Prompt engineering

6 lessons

Learn to write prompts that actually work. Focuses on prompting strategies, evaluation frameworks, and systematic testing approaches.

Tool use

13 lessons

Extend Claude with custom tools and functions. Build apps with function calling, multi-turn tool interactions, batch tool calling, and leverage built-in utilities.

Retrieval Augmented Generation

10 lessons

Implementation guide for production RAG systems. Covers text chunking, embeddings, hybrid search with BM25, multi-index architectures, reranking, and contextual retrieval.

Model Context Protocol

12 lessons

The protocol for building modular AI applications. Define custom tools and resources, implement MCP servers and clients, handle the full integration lifecycle.

Agents

7 lessons

Two powerful Anthropic tools in action. Claude Code accelerates development workflows, Computer Use automates UI interactions. Includes MCP integration patterns.