This course covers using Claude models on Google Cloud. You'll implement core API features like streaming and tool use, build systematic prompt evaluation pipelines, understand RAG systems, and investigate agent architectures.
Claude on Google Cloud
Working with Anthropic models through Google Cloud's Agent Platform: setup, prompting, tool use, RAG, agents, and production deployment patterns.
- Set up and configure Claude models through Google Cloud's Agent Platform
- Implement multi-turn conversations with proper message handling and context management
- Design and evaluate prompts using systematic testing workflows and automated grading techniques
- Apply prompt engineering principles including XML tag structuring, example-based learning, and output control
- Build tool-use implementations enabling Claude to interact with external functions and APIs
- Develop RAG pipelines using text chunking, embeddings, BM25 search, and contextual retrieval techniques
- Utilize advanced Claude features including vision capabilities, PDF processing, citation generation, and prompt caching
- Implement the Model Context Protocol for creating custom tools, resources, and prompt templates
- Design agent-based workflows with parallelization, chaining, and routing patterns for complex AI systems
Devs who want to add AI features to their apps
- Proficiency in Python programming
- Basic knowledge of handling JSON data
- A Google Cloud account with Agent Platform access
- A Claude API key alongside your Google Cloud account, because the project in the Model Context Protocol section calls the Claude API directly
Inside the course
Accessing Claude with the API
Start here for the fundamentals. Covers API authentication, basic requests, conversation management, system prompts, and structured output generation.
Prompt evaluation
Prompt engineering techniques
Learn to write prompts that actually work. Focuses on prompting strategies, evaluation frameworks, and systematic testing approaches.
Tool use with Claude
Extend Claude with custom tools and functions. Build apps with function calling, multi-turn tool interactions, batch tool calling, and leverage built-in utilities.
Retrieval Augmented Generation
Implementation guide for production RAG systems. Covers text chunking, embeddings, hybrid search with BM25, multi-index architectures, reranking, and contextual retrieval.
Features of Claude
Model Context Protocol
The protocol for building modular AI applications. Define custom tools and resources, implement MCP servers and clients, handle the full integration lifecycle.
Agents and workflows
Architecture patterns for autonomous AI systems. Understand parallel execution, operation chaining, conditional routing, and effective debugging strategies.