Documents and search results you send go into Claude's context window. A long PDF takes up many tokens there. Each turn of a growing conversation adds more tokens.
This course teaches you to give Claude the right files and search results, know their cost in tokens, and fit them inside the context window.
When you finish, you can keep an agent going through many turns without running out of room in the context window. You can save time and money by caching the system prompt or documents that every request repeats. And with citations on, your users can check Claude's answers against your documents.
Prerequisites
You should have made a first request already. The agent lessons also assume you know tool calls and the agent loop, which Claude Platform 101 teaches. The code is Python, and reading it is enough.
Who this course is for
This course fits you if your requests are growing toward the limit of Claude's context window. For example, your app sends more and more files, or your agent's conversations keep getting longer.
The lessons use the Messages API, one of two ways to build with Claude. You write each request and any agent loop yourself. The other way is Claude Managed Agents(opens in new tab), now in beta. It runs the loop and tools for you, reads files you upload, and has prompt caching and compaction built in.












