Loading

Introduction to agent skills

Teach Claude Code your standards once with skills, so it applies them consistently.

6 lessons1 hrNo completion badge
What you’ll learnBy the end of this course, you’ll be able to
  • Explain what skills are, where they live, and how Claude Code matches them to requests
  • Create a skill from scratch with valid SKILL.md frontmatter and verify it loads
  • Write effective skill descriptions and pre-approve tools with allowed-tools
  • Organize larger skills using progressive disclosure, reference files, and executable scripts
  • Choose between skills, CLAUDE.md, subagents, hooks, and MCP servers for a given use case
  • Share skills through project repositories, plugins, enterprise managed settings, and custom subagents
  • Diagnose triggering, loading, priority-conflict, and runtime issues with the skills validator and claude --debug

Skills let you stop repeating yourself and start teaching Claude once. Instead of pasting the same guidance into every prompt, you write it down in a place Claude Code reads automatically when a request matches, and it applies consistently every time.

This course takes you from your first SKILL.md to a full skills-based workflow that keeps Claude consistent, context-efficient, and aligned with your team's standards.