Loading

Introduction to Claude Cowork

Delegate multi-step work to Claude in Cowork: set up workspaces, give context, run task loops, and use plugins for research, documents, and browser tasks.

2.5 hr1 quiz
What you’ll learnBy the end of this course, you’ll be able to
  • Explain what Claude Cowork is and the kind of work it is for
  • Set up a working folder, connectors, and permission mode, and apply safe-working habits as Cowork acts on your behalf
  • Delegate a multi-step task end to end: write the prompt, answer clarifying questions, steer mid-task, and review the deliverable
  • Run recurring work with scheduled tasks, and start or check on a task from your phone or any browser
  • Give Cowork standing context through global instructions and projects
  • Build skills for your recurring processes and install, customize, or bundle them into plugins
  • Extend Cowork to browser-based tools with Claude in Chrome and to Office documents with Claude for Microsoft 365
  • Validate a skill with evals and share team plugins through your organization's marketplace
Who it’s for

Knowledge workers whose day is spent moving information between files, apps, and tools and want Claude to take on real, multi-step work.

Before you start
  • A paid Claude plan (Pro, Max, Team, or Enterprise); the Claude desktop app for the lessons that work on folders on your computer
  • Comfort with everyday desktop apps — no coding or command-line experience needed

Cowork is Claude working directly with your files, folders, and apps — reading, editing, and producing real outputs. It turns a conversation with Claude into a working session: you describe the task, Claude plans and executes it, and you steer along the way.

This course gets you from first launch to confident daily use. You'll run your first end-to-end task, give Claude standing context with projects, skills, and plugins, bring Claude into Chrome, Word, Excel, PowerPoint, and Outlook, and learn the habits that keep multi-step work safe to share with your team.

Inside the course

Meet Claude Cowork

4 lessons

What Cowork is, how to set it up, and your first end-to-end task: describe it, watch Claude plan and execute, and steer along the way.

Make Claude Cowork yours

4 lessons

Give Claude standing context with global instructions and projects, then build skills and install plugins so Claude knows your vocabulary, your steps, and the outputs you expect.

Use Claude wherever you work

2 lessons

Drive web apps with Claude in Chrome, and work inside Word, Excel, PowerPoint, and Outlook with the Claude add-ins for each.

Sharing and safety in Claude Cowork

4 lessons

Work safely by reviewing plans and outputs, validate skills before you rely on them, and share plugins and workflows with your team.