Who it's for
Knowledge workers who have recently gained access to Claude Tag in their channels. If you are responsible for setting Claude Tag up for others in your organization, start with the admin setup guide(opens in new tab).
Before you start
- Claude Tag is installed in your team's workspace, so it can join channels there.
- You have access to Claude Tag in one or more channels. Some organizations limit it to certain roles(opens in new tab), so if tagging it returns an access message, ask your admin.
- Helpful, not required: you have used Claude in a chat.
How to approach this course
You work with Claude Tag in your channels and threads, by writing to it the way you write to a teammate. In a channel, Claude has its own account, can use the tools your team has connected there, and keeps notes about how the channel works that everyone's saved corrections add to. This course shows you how to hand it work, check the results, and make it more useful for your team over time. Three habits run through every lesson:
Work with it as you would a colleague. Ask it where you would ask a person. Give it real jobs to finish, the kind you would otherwise do yourself or hand to a teammate, and correct it as it works. It can already read the channels it is in, so it starts from your team's context.
Work where the team works. Keep the work in the channel it belongs to, so colleagues can see it, correct it, and continue it, and so what Claude learns there helps everyone in the channel.
Extend trust a step at a time. Give Claude and yourself ways to check the work. Once its results on one kind of task are reliably good, let it do more on its own: reply without being tagged, repeat tasks on a schedule, and look after something ongoing.












