No published model comparison has seen your prompt. An eval is a test on your own cases that gives you a number to decide from. Each of the four main lessons shows a short video, then how Meridian, a fictional engineering consultancy, built and ran an eval for one prompt. In three of those four, you find the line of its code, prompt, or workflow file that does each job. There's no script to download. Afterwards you build your own eval the same way. You leave able to choose a model and prompt from evidence and keep checking after launch. Pass the graded quiz to earn your completion badge.
Who this course is for
This course is for you if you have a working prompt and no graded eval. The lessons stick to prompts that run as a single call to the Messages API. It doesn't cover evaluating agents or measure latency.
Prerequisites
Take Claude Platform 101 first unless you can call the Messages API and read the response. The code is Python, plus one GitHub Actions workflow in YAML in the "Evals in production" lesson. Reading them is enough. That lesson assumes you know pull requests and CI checks. Your own eval needs a Claude Console account, an API key, and real inputs with expected answers.
The code calls the Claude API. The Batch API in "Evals in production" isn't available on Amazon Bedrock(opens in new tab) or Claude Models on Google Cloud (Google managed)(opens in new tab). On Google managed, the judge in "Build a minimum viable eval" runs only if your organization's policy allows structured outputs(opens in new tab).





