Loading

Introduction to Model Context Protocol

Build MCP servers and clients from scratch with the Python SDK, covering the three core primitives—tools, resources, and prompts—that connect Claude to external services.

1 hr1 quiz
What you’ll learnBy the end of this course, you’ll be able to
  • Understand MCP architecture and how it shifts tool definition and execution burden from your server to specialized MCP servers
  • Learn about MCP's transport-agnostic communication system and the message types used between clients and servers
  • Explore the complete request-response flow from user queries through MCP clients to external services and back to Claude
  • Build MCP servers using the Python SDK with decorators to define tools instead of writing JSON schemas manually
  • Implement document management functionality with tools for reading and editing documents using Field descriptions and type hints
  • Use the built-in MCP Server Inspector to test and debug your server functionality in a browser-based interface
  • Define resources for exposing read-only data, including both direct resources with static URIs and templated resources with parameters
  • Implement resource reading functionality in clients with proper MIME type handling for JSON and text content
  • Build prompts that provide pre-crafted, high-quality instructions for common workflows like document formatting
  • Understand when to use each MCP primitive: tools (model-controlled), resources (app-controlled), and prompts (user-controlled)
  • Examine practical integration patterns including autocomplete functionality and context injection for AI conversations
Who it’s for

Engineers who want to integrate Claude with external tools and services without writing tons of boilerplate integration code

Before you start
  • Basic Python programming experience
  • Understanding of async/await patterns
  • Familiarity with API concepts
  • An Anthropic API key, for the chat application you run in later lessons

This course covers MCP, a protocol for connecting Claude to external services and data sources without manually writing tool schemas. You'll learn to build both MCP servers that expose tools, resources, and prompts, and MCP clients that consume them. The course includes a hands-on project where you implement a document management system using MCP.

Inside the course

Introduction

2 lessons

Start with understanding MCP's architecture and why it exists.

Hands-on with MCP servers

2 lessons

Build your first MCP server with tools using the Python SDK, then test it with the built-in inspector.

Connecting with MCP clients

5 lessons

Build the client side to communicate with MCP servers. Implement resources for direct data access and prompts for pre-built instructions. See how everything connects in a complete application flow.