Loading

Introduction to subagents

Delegate tasks to Claude Code subagents that work in their own context windows and return focused summaries.

4 lessons45 minNo completion badge
What you’ll learnBy the end of this course, you’ll be able to
  • Explain how subagents work: how Claude Code spins up a separate context window, how inputs flow in, and how summaries come back
  • Create custom subagents by asking Claude to write them, for workflows like code review and documentation generation
  • Design reliable subagents with structured output formats, obstacle reporting, and limited tool access
  • Decide when subagents help most and recognize the common anti-patterns to avoid

Subagents are one of the most practical ways to get more out of longer Claude Code sessions. They let you delegate tasks to isolated assistants that do their work separately and return just the information you need — keeping your main context window clean and your conversations focused.