Loading

Model Context Protocol: Advanced topics

Go beyond MCP basics: sampling, notifications, and roots, with interactive walkthroughs of each protocol flow.

11 lessons1.5 hr1 quizCompletion badge
What you’ll learnBy the end of this course, you’ll be able to
  • Understand how MCP servers can request language model calls through connected clients via sampling, shifting AI costs and complexity from server to client
  • Implement real-time feedback using context objects, logging callbacks, and progress reporting for long-running operations
  • Use roots to grant MCP servers access to specific directories with security boundaries and user-friendly file discovery
  • Distinguish between request-result pairs and notification messages in the MCP message specification, and understand bidirectional communication patterns
  • Understand how MCP clients and servers communicate over standard input/output streams, including the required initialization handshake sequence
  • Explain how Server-Sent Events (SSE) enable server-to-client communication over HTTP, including session management and dual-connection architectures
  • Recognize how configuration flags affect functionality, particularly server-initiated requests and streaming capabilities
  • Decide when to use stateless HTTP for horizontal scaling with load balancers, weighing the trade-offs between stateful and stateless server configurations
  • Choose appropriate transport methods based on deployment requirements, functionality needs, and scaling constraints
Who it’s for

Engineers building production MCP servers who need to understand the protocol's advanced capabilities

Before you start
  • Basic understanding of MCP servers and clients
  • Familiarity with async programming patterns

This course covers the technical implementation of MCP servers and clients, from basic message passing to production deployment strategies. You'll learn how MCP enables language models like Claude to interact with external tools and data sources through standardized protocols, transports, and message formats.

Inside the course

Core MCP features

Learn the advanced features that make MCP servers more powerful. Covers sampling to offload AI costs to clients, implementing progress notifications for better UX, and using roots to safely handle file access.

Transports and communication

Understand how MCP messages flow between clients and servers. Explores the JSON message protocol, STDIO transport for local development, and the complexities of StreamableHTTP including when to sacrifice features for scalability.

Assessment and next steps