Loading

Teaching AI Fluency

Equips academic faculty and instructional designers to teach and assess AI fluency in instructor-led settings. Builds on the 4D AI Fluency Framework with strategies for assessment, assignment design, and discipline-specific application.

4.5 hr1 quiz
What you’ll learnBy the end of this course, you’ll be able to
  • Select and adapt a linear, non-linear, focused, or loop-based approach to teaching the AI Fluency Framework for your students and context
  • Teach the Delegation-Diligence and Description-Discernment loops as connected strategic and tactical processes
  • Apply outcome, process, and reflection-based assessment strategies to evaluate the 4D competencies
  • Design authentic, iterative assignments that develop AI Fluency while keeping grading manageable
  • Analyze AI's impact on curriculum, pedagogy, and assessment in your discipline
  • Create discipline-specific applications of the 4Ds in collaboration with colleagues

At Anthropic, we believe that empowering people with AI, and ensuring that AI makes safe contributions to society, requires engaging with a wide range of human perspectives and experiences. Responsible AI development and engagement isn't something any single discipline or viewpoint can fully address. It demands collaborative approaches that span a wide range of technical, creative, business, scientific, and educational domains. That's why we partnered with educators who bring complementary expertise to create this course on AI collaboration for educators.

This course empowers faculty, instructional designers, and educational leaders to apply the 4D Framework to their own educational practice. Participants will learn to apply the 4D Framework to their own teaching practice, using AI as a thinking partner to enhance course design, create coherent learning materials, and develop authentic assessments while modeling responsible AI collaboration for their students.

This course is the result of a long partnership between Anthropic and professors Rick Dakan from Ringling College of Art and Design and Joseph Feller from University College Cork. It builds on their experiences in training fellow educators and teaching the AI Fluency Framework to their students, and on feedback and questions that arose from our earlier course: AI Fluency: Framework & Foundations This course answers the question: how can I apply this framework to my personal teaching practice?

The work was supported in part by the Higher Education Authority (Ireland) through the National Forum for the Enhancement of Teaching and Learning.

This course lightly covers the foundational AI Fluency concepts. However, for deeper understanding, participants should complete AI Fluency: Framework & Foundations before beginning this educator-focused curriculum.

It is also recommended that learners have active teaching or curriculum development responsibilities as well as access to an AI chat tool for hands-on practice. Examples in this course will use Claude.ai, but any chatbot will work.

About this course

Acknowledgments and license

Copyright 2025 Rick Dakan, Joseph Feller, and Anthropic. Released under the CC BY-NC-SA 4.0 license. This course is based on The AI Fluency Framework by Dakan and Feller. Supported in part by the Higher Education Authority, Ireland, through the National Forum for the Enhancement of Teaching and Learning.

Completion badge

After finishing the course, you will have the opportunity to take a final assessment and earn a completion badge.

Inside the course

Introduction and approaches to teaching AI Fluency

3 lessons

Scaffolding student AI Fluency through the 4D Framework.

Assessing AI Fluency

2 lessons

Designing assessments and assignments that develop and measure student AI Fluency alongside disciplinary expertise.

AI's Impact on disciplinary content

2 lessons

Building institutional capacity for responsible and meaningful AI integration in pedagogy, assessment, and curricula across disciplines.